# Changelog

## [0.2.4](https://github.com/anthropics/ClaudeForFoundationModels/compare/0.2.3...0.2.4) (2026-12-21)


### Features

* **models:** add Opus 5.6, Sonnet 5.6 and Fable 5.2 ([#47](https://github.com/anthropics/ClaudeForFoundationModels/issues/47)) ([71bb603](https://github.com/anthropics/ClaudeForFoundationModels/commit/71bb603ba5d87bc3c6b6db0d204008a242149256))

## [0.2.3](https://github.com/anthropics/ClaudeForFoundationModels/compare/0.2.2...0.2.3) (2026-10-07)


### Features

* **models:** add claude-haiku-5-5 ([#40](https://github.com/anthropics/ClaudeForFoundationModels/issues/40)) ([eb0713d](https://github.com/anthropics/ClaudeForFoundationModels/commit/eb0713d516e0e00cafb856f1f66b730d6768abae))

## [0.2.2](https://github.com/anthropics/ClaudeForFoundationModels/compare/0.2.1...0.2.2) (2026-09-28)


### Features

* **models:** add claude-sonnet-5-5  ([231d420](https://github.com/anthropics/ClaudeForFoundationModels/commit/231d4203c2a71594dc7566bb8110a7e2f31ca554))

## [0.2.1](https://github.com/anthropics/ClaudeForFoundationModels/compare/0.2.0...0.2.1) (2026-09-22)


### Features

* add claude-opus-5-5 ([#36](https://github.com/anthropics/ClaudeForFoundationModels/issues/36)) ([d34120a](https://github.com/anthropics/ClaudeForFoundationModels/commit/d34120a0d9a3e025c647f0db43455f5d9faf936e))

## [0.2.0](https://github.com/anthropics/ClaudeForFoundationModels/compare/0.1.4...0.2.0) (2026-09-09)


### ⚠ BREAKING CHANGES

* adopt Xcode 27 beta 5 and replay assistant turns as the API sent them ([#24](https://github.com/anthropics/ClaudeForFoundationModels/issues/24))

### Features

* add claude-fable-5 and claude-fable-5-1 ([#35](https://github.com/anthropics/ClaudeForFoundationModels/issues/35)) ([91a3e04](https://github.com/anthropics/ClaudeForFoundationModels/commit/91a3e042a1dafeb7c1457f24672e3638fc9c8bd0))
* add server-side fallbacks ([#32](https://github.com/anthropics/ClaudeForFoundationModels/issues/32)) ([9eae924](https://github.com/anthropics/ClaudeForFoundationModels/commit/9eae92421a43c4e6e20276d942a4e019379b3cd5))
* adopt Xcode 27 beta 5 and replay assistant turns as the API sent them ([#24](https://github.com/anthropics/ClaudeForFoundationModels/issues/24)) ([bd45913](https://github.com/anthropics/ClaudeForFoundationModels/commit/bd4591338e0c3f4798ea38be57ce77ab6934ffb3)), closes [#23](https://github.com/anthropics/ClaudeForFoundationModels/issues/23)
* attribute requests to a user profile ([#33](https://github.com/anthropics/ClaudeForFoundationModels/issues/33)) ([ae91954](https://github.com/anthropics/ClaudeForFoundationModels/commit/ae9195475ad96d9d7f5455a918aea66fdb2dbb14))


### Bug Fixes

* keep the system prompt identical across plain and guided turns ([#29](https://github.com/anthropics/ClaudeForFoundationModels/issues/29)) ([5fa5a8b](https://github.com/anthropics/ClaudeForFoundationModels/commit/5fa5a8ba8050223613cd28dfdada117fb37584ee))
* refuse redirects that leave the configured base URL's authority ([#25](https://github.com/anthropics/ClaudeForFoundationModels/issues/25)) ([fd965bf](https://github.com/anthropics/ClaudeForFoundationModels/commit/fd965bfb9f2d871e4345ecd65557d01f51588ccf))

## [0.1.4](https://github.com/anthropics/ClaudeForFoundationModels/compare/0.1.3...0.1.4) (2026-07-24)


### Features

* add claude-opus-5 ([#21](https://github.com/anthropics/ClaudeForFoundationModels/issues/21)) ([cfad801](https://github.com/anthropics/ClaudeForFoundationModels/commit/cfad8014a79e054c3b9105816c298b143acbc384))
