# Claude for Foundation Models

Use Claude as a server-side language model through Apple's [Foundation Models](https://developer.apple.com/documentation/foundationmodels) framework. The package conforms Claude to the framework's `LanguageModel` protocol, so you drive it with the same `LanguageModelSession` API you use for Apple's on-device model — `respond(to:)`, streaming, guided generation, and tool calling all work the same way.

> **Beta.** This package targets the Foundation Models server-side language model API introduced in the OS 27 betas. APIs may change before general availability.

## Contents

- [Requirements](#requirements)
- [Installation](#installation)
- [Quick start](#quick-start)
- [Example](#example)
- [Choosing a model](#choosing-a-model)
- [Authentication](#authentication)
- [Streaming](#streaming)
- [Structured output](#structured-output)
- [Server-side tools](#server-side-tools)
- [Error handling](#error-handling)
- [What this package provides](#what-this-package-provides)
- [Support](#support)
- [License](#license)

## Requirements

- iOS 27, macOS 27, visionOS 27, or watchOS 27 (beta) — the OS releases whose Foundation Models framework supports server-side language models.
- Xcode 27 (beta).
- A credential: an App Attest client ID from the Anthropic console, or an API key for simulator development. See [Authentication](#authentication).

## Installation

Add the package to your `Package.swift`:

```swift
dependencies: [
  .package(url: "https://github.com/anthropics/ClaudeForFoundationModels.git", from: "0.1.0")
]
```

Or in Xcode: **File ▸ Add Package Dependencies…** and enter the repository URL.

Then add `ClaudeForFoundationModels` to your target's dependencies and import it alongside `FoundationModels`:

```swift
import FoundationModels
import ClaudeForFoundationModels
```

## Quick start

```swift
import FoundationModels
import ClaudeForFoundationModels

let model = ClaudeLanguageModel(
  name: .sonnet5,
  auth: .apiKey(ProcessInfo.processInfo.environment["ANTHROPIC_API_KEY"] ?? "")
)

let session = LanguageModelSession(model: model)
let response = try await session.respond(to: "Plan a 4-day trip to Buenos Aires.")
print(response.content)
```

`ClaudeLanguageModel` is the entry point. Pass it to `LanguageModelSession` and use the session exactly as you would with any Foundation Models provider.

## Example

[`Examples/ClaudeExample`](Examples/ClaudeExample) is a runnable command-line target that streams one chat turn through `LanguageModelSession` to the terminal, with token usage at the end (running it requires a macOS 27 host):

```sh
ANTHROPIC_API_KEY=<key> swift run ClaudeExample "What should I see in Kyoto?"
```

Pass `--search` to enable server-side web search for the turn:

```sh
ANTHROPIC_API_KEY=<key> swift run ClaudeExample --search "Top spaceflight news this week?"
```

## Choosing a model

Model identifiers are values of `ClaudeModel`. Use a compiled-in constant, or construct one with explicit capabilities for an ID that isn't compiled in yet (see [Capabilities](#capabilities)):

```swift
ClaudeLanguageModel(name: .opus5_5, auth: auth)
```

Constants mirror API model IDs (`.opus5_5` is `claude-opus-5-5`) and carry each model's capabilities. New models ship as new constants in package releases.

Dateless model IDs like `claude-opus-5-5` (the 4.6 generation onward) are pinned snapshots, not evergreen pointers — the model behind an ID doesn't change underneath you.

### Capabilities

Each model declares what it accepts — sampling parameters, effort levels, adaptive thinking, structured output, and image input. The bridge uses this to decide which request fields to send, since sending a field a model rejects is a hard error. The constants carry the right capabilities. For an ID that isn't compiled in, declare what the model accepts:

```swift
let model = ClaudeModel(
  id: "claude-experimental-x",
  capabilities: .init(effortLevels: [.low, .high], structuredOutput: true)
)
ClaudeLanguageModel(name: model, auth: auth)
```

### Effort

Pin a Claude effort level for every request with `fixedEffort:`. It takes precedence over the framework's per-request reasoning hints. The API defaults to `high` when no effort is sent:

```swift
ClaudeLanguageModel(name: .opus5_5, auth: auth, fixedEffort: .xhigh)
```

The framework's reasoning levels map to effort per request: `.light` → `low`, `.moderate` → `medium`, `.deep` → `high`, and `.custom` accepts a Claude effort name directly (`"xhigh"`, `"max"`). Levels a model doesn't accept are dropped — a reasoning level is a hint, not a contract.

The level must be one the model accepts — each model declares which of the five levels (`low`, `medium`, `high`, `xhigh`, `max`) it takes.

### Fallbacks

Some models decline requests in certain policy areas, such as cybersecurity or biology. Name fallback models with `fallbacks:`, and the API retries a declined request on them, in order, within the same request:

```swift
ClaudeLanguageModel(name: .opus5_5, auth: auth, fallbacks: [.opus4_8])
```

You can name up to three fallbacks, and each one must be a model that the requested model allows as a fallback. To use the requested model's default fallback configuration instead, pass `fallbacks: .serverDefault`. The API then picks the fallback that's recommended for the policy area of the refusal, and for an area with no recommended fallback, the refusal stands.

A model can decline after it has started to answer. The fallback model then continues from the declining model's text, so the response reads as one answer. An empty text segment marks the handover, and the response entry reports it:

```swift
for case .response(let entry) in session.transcript {
  if let handover = entry.claudeHandovers.last {
    print("\(handover.fromModelID) declined, and \(handover.toModelID) finished the answer")
  }
}
```

After a fallback, the API serves the conversation's next requests straight from the fallback model, for about an hour. Those responses have no handover. To see which model served a response, use `entry.claudeModelID`.

Each fallback gets the thinking and effort it accepts, the same way the requested model does. With `fixedEffort:`, each fallback gets the closest level it accepts. A fallback can also narrow what the model offers. A schema or an image needs every model in the chain to support it, and sampling parameters are sent only when every model accepts them. `session.usage` counts the tokens of the model that served each response, not the tokens of a declined attempt. With `.proxied`, the relay has to forward the `anthropic-beta` header, because fallbacks need it.

## Authentication

Set the credential with the `auth:` parameter.

```swift
// Recommended. Register the app in the Anthropic console to get a client ID;
// each install then proves it's a genuine, unmodified copy via App Attest,
// and usage bills to your workspace. The app ships no key and needs no
// developer backend. Works in development and production; requires a
// physical device.
ClaudeLanguageModel(name: .sonnet5, auth: .appAttest(clientID: "clid_..."))

// An API key is useful for simulator iteration. A bundled key is
// extractable from a shipping app, so don't release with one.
ClaudeLanguageModel(name: .sonnet5, auth: .apiKey("..."))

// Your own backend. The relay at `baseURL` adds the credential server-side;
// the app ships no key. `headers` are sent on every request so the proxy
// can authorize the caller — pass `[:]` if it needs none.
ClaudeLanguageModel(
  name: .sonnet5,
  auth: .proxied(headers: ["X-App-Token": "..."]),
  baseURL: URL(string: "https://api.yourapp.com/claude")!
)
```

### App Attest

`.appAttest` needs three things:

- **A registered app.** Register the app's team ID and bundle ID in the
  [Anthropic console](https://platform.claude.com/settings/workspaces/default/app-integrations).
  The client ID it issues is public configuration that is safe to include in
  the app binary.
- **The App Attest capability.** Add the App Attest entitlement to the app
  (`com.apple.developer.devicecheck.appattest-environment`); this requires an
  explicitly registered App ID.
- **A physical device.** Simulators and hardware without a Secure Enclave
  throw `ClaudeError.attestationUnsupported` — keep `.apiKey` for simulator
  iteration.

The first request on a fresh install attests the device with Apple (a few
seconds, once per install). Front that cost at app launch instead of paying
it on the first prompt:

```swift
try await model.authenticateIfNeeded()
```

This throws if attestation fails — an unregistered client ID, an unsupported
device — so the app learns before the user's first prompt does.
`session.prewarm()` also starts attestation, but as a fire-and-forget hint
with no error reporting; prefer `authenticateIfNeeded()` when the app should
react to failure. After first run, requests reuse a cached short-lived token
from the Keychain, and renewing an expired token costs only a local Secure
Enclave signature and one short round trip (two after an app relaunch);
renewal never repeats the attestation.
Credentials are device-bound and never sync or back up.

### User profiles

If your app makes requests on behalf of its users, attribute each request to that user's profile. Your backend creates one profile per user with the API's user profiles endpoints (`/v1/user_profiles`). It stores the profile's ID with the user, and passes that ID to the app. The app then passes the ID when it creates the model:

```swift
ClaudeLanguageModel(name: .opus5_5, auth: auth, userProfileID: profileID)
```

The bridge sends the ID in the `anthropic-user-profile-id` header on every request, along with the `user-profiles-2026-08-18` beta. The API checks the ID, so an unknown ID fails the request. With `.proxied`, the relay has to forward both headers.

## Streaming

`streamResponse(to:)` returns the response incrementally. Each element is a cumulative snapshot:

```swift
let stream = session.streamResponse(to: "Summarize today's top science stories.")
for try await partial in stream {
  print(partial.content)
}
```

## Structured output

Annotate a type with `@Generable` and request it with `generating:`. The model returns a value of that type:

```swift
@Generable
struct Trip {
  @Guide(description: "Destination city") var destination: String
  @Guide(description: "Length in days") var days: Int
}

let response = try await session.respond(to: "Plan a trip to Tokyo.", generating: Trip.self)
print(response.content.destination)
```

Structured output requires a model whose capabilities include it (all compiled-in constants do).

## Server-side tools

Server-side tools run on Anthropic's infrastructure within a single round-trip — web search, web fetch, and code execution. Configure them per model with `serverTools:`:

```swift
let model = ClaudeLanguageModel(
  name: .sonnet5,
  auth: auth,
  serverTools: [
    .webSearch(maxUses: 5),
    .codeExecution,
  ]
)
```

`.webSearch` and `.webFetch` accept a `domains:` filter — `.unrestricted` (the default), `.allowing([...])`, or `.blocking([...])` — and an optional `maxUses`. These are distinct from the framework's `tools:` array, which holds client-side tools the framework invokes on the device.

In the transcript, a response entry's segments run in the order the model produced them: prose in text segments and, wherever the model searched, fetched, or ran code, an empty segment holding that call's place. Ask the entry which it is to render the activity inline; a call appears as soon as the model issues it, with its `outcome` filled in when the result arrives in the same response:

```swift
for case .response(let entry) in session.transcript {
  for segment in entry.segments {
    if let activity = entry.claudeServerToolActivity(for: segment) {
      if case .webSearch(let search) = activity.content { print("Searched for \(search.query)") }
    } else if case .text(let text) = segment {
      print(text.content)
    }
  }
}
```

To render searches inline while the answer is still streaming, walk the snapshot's entries the same way:

```swift
for try await snapshot in session.streamResponse(to: prompt) {
  for case .response(let entry) in snapshot.transcriptEntries {
    for segment in entry.segments {
      // text or activity, as above
    }
  }
}
```

`session.transcript.claudeServerToolActivities` lists every round-trip in the conversation, and also pairs a result that only arrived in a later response (when the model called one of your tools alongside the search).

Everything the API needs back on later turns (thinking signatures, search results, citations, a search that was still running when the model called one of your tools) is kept on the transcript entries under a reserved `claude.content` metadata key and replayed for you, including across a persisted `Transcript`. Treat that key's value as opaque.

## Error handling

Provider errors that don't map onto a Foundation Models `LanguageModelError` surface as `ClaudeError`. Pattern-match to drive product flows:

```swift
do {
  let response = try await session.respond(to: prompt)
  print(response.content)
} catch ClaudeError.missingCredential {
  // Prompt for an API key.
} catch {
  // Foundation Models errors (guardrails, context length, decoding) and transport errors.
}
```

## What this package provides

The public surface is Apple's Foundation Models provider conformance plus the configuration types that reach it — `ClaudeLanguageModel`, `ClaudeModel`, `AuthMode`, and `ClaudeServerTool`. It is not a general-purpose Anthropic Messages API client.

## Support

**Maintenance status:** maintained on a best-effort basis, provided as is, and not accepting external contributions.

Bug reports and feedback are welcome — please [open an issue](../../issues). We triage issues and address them on a best-effort basis.

## License

Apache 2.0 — see [LICENSE](LICENSE).

Copyright 2026 Anthropic PBC
